---
title: Change tools or instructions without failing the prefix check
url: https://platform.claude.com/docs/en/build-with-claude/preserved-thinking/change-tools-or-instructions
description: Send an instruction, tool, reminder, or summary, resume a saved conversation, or pass on other people's requests, so that Claude keeps its earlier thinking.
featureMetadata:
  status: stable
  supportedModels:
    - claude-fable-5-2
    - claude-mythos-5-2
    - claude-fable-5-1
    - claude-mythos-5-1
    - claude-opus-5-6
    - claude-opus-5-5
    - claude-sonnet-5-6
    - claude-sonnet-5-5
    - claude-haiku-5-5
  supportedPlatforms:
    Claude API: stable
    Amazon Bedrock: stable
    Amazon Bedrock (bedrock-runtime): stable
    Claude Platform on AWS: stable
    Claude Models on Google Cloud (Anthropic managed): stable
    Claude Models on Google Cloud (Google managed): stable
    Microsoft Foundry: stable
---

To update tools, instructions, or other context, leave everything you sent as it was. Add the update at the end of the conversation, and keep it there on later requests.

On [models with preserved thinking](https://platform.claude.com/docs/en/build-with-claude/preserved-thinking/prefix-checks#outcomes), changing the system prompt, tools, or an earlier message can make the thinking after it invalid. The request then fails the [prefix check](https://platform.claude.com/docs/en/build-with-claude/preserved-thinking/prefix-checks#prefix-check) and can get a 400 error.

## Send assistant turns back exactly

Send back the whole `content` array of each response, in order, including thinking blocks whose text is empty. A block with empty text is complete, because its `signature` holds the reasoning, encrypted. A turn that holds a [`fallback` block](https://platform.claude.com/docs/en/build-with-claude/refusals-and-fallback/server-side-fallback/responses#send-the-turn-back) has its own rule.

[Serializers, filters, and stream parsers](https://platform.claude.com/docs/en/build-with-claude/preserved-thinking/change-tools-or-instructions#append-assistant-turns-exactly-as-returned-details) can break this.

## Change instructions

Keep the top-level system prompt the same on every request. On a [model that accepts system messages](https://platform.claude.com/docs/en/build-with-claude/mid-conversation-system-messages#feature-availability), put a new instruction in a `role: "system"` message. Claude treats it as coming from you, the operator:

```json
{
  "role": "system",
  "content": "Plan mode is off. You can edit files."
}
```

Add the message after the newest user message, even [one with tool results](https://platform.claude.com/docs/en/build-with-claude/preserved-thinking/change-tools-or-instructions#new-instructions-details). When Claude’s turn is last, wait until the next user message is in place. A request that breaks the [placement rules](https://platform.claude.com/docs/en/build-with-claude/mid-conversation-system-messages#limitations) gets a 400 error.

Send a system message only when something has changed, and leave it in place for the rest of the conversation. Deleting or rewording it makes the thinking after it invalid.

A system message doesn’t guarantee that Claude follows an instruction, so apply limits such as read-only mode in the code that runs your tools.

These cases have their own guidance:

* **A reminder for one turn:** [Send a system message that clears itself](https://platform.claude.com/docs/en/build-with-claude/preserved-thinking/change-tools-or-instructions#per-turn-reminders).
* **Words your user types during a tool loop:** [Add them to the user message](https://platform.claude.com/docs/en/build-with-claude/preserved-thinking/change-tools-or-instructions#user-words).
* **A decision or handoff note after tool results on Claude Opus 5.6:** [Start with a line that introduces it](https://platform.claude.com/docs/en/build-with-claude/mid-conversation-system-messages#placement-after-tool-results), or the model might ignore it.
* **A question that asks Claude Sonnet 5.6 for only a number:** [Put your instruction before the question](https://platform.claude.com/docs/en/build-with-claude/mid-conversation-system-messages#number-only-questions) in the user message, or the model might miscalculate.

## Text that other people can edit

Ask whether your user would expect Claude to trust a file, such as an `AGENTS.md` or `CLAUDE.md` that other people can edit, or stored memory. If not, send its text only in a `tool_result` block, the first version included. For why, see [Indirect prompt injection](https://platform.claude.com/docs/en/test-and-evaluate/strengthen-guardrails/mitigate-jailbreaks#indirect-prompt-injection).

Don’t put such text in a system message or in the text of a user message, and in new conversations, don’t put it in `system`.

When you load such a file or it changes, tell Claude to read it with a tool, and don’t include its text. Or, after the next user message, append the tool call and its result yourself: an `assistant` message with a `tool_use` block, then a `user` message whose `tool_result` block holds the text. For the steps, see [Write the tool call yourself](https://platform.claude.com/docs/en/build-with-claude/preserved-thinking/change-tools-or-instructions#write-the-tool-call).

A file that your user expects Claude to follow can go in a user message. An instruction file that only you control can go in a system message: load it once, and append each updated version.

## Update the date, files, or other context

Build `system` and the first message once, and send them unchanged on every request.

Put an updated value in its own text block of the user message you’re about to send, [after any tool results](https://platform.claude.com/docs/en/build-with-claude/preserved-thinking/change-tools-or-instructions#user-words):

```json
{
  "role": "user",
  "content": [
    { "type": "text", "text": "Environment update: the current branch is now release-2." },
    { "type": "text", "text": "Run the tests again." }
  ]
}
```

State it only when it changes, and leave it there.

Store any context that your code adds to a message with that message. Otherwise the next request sends something different before the same thinking.

## Add, remove, or turn off tools

Keep `tools` the same on every request. Adding, changing, or removing a tool there, other than [a deferred one](https://platform.claude.com/docs/en/build-with-claude/preserved-thinking/change-tools-or-instructions#deferred-tools), makes the thinking already in the conversation invalid, because `tools` comes before all of it. One reworded sentence in a description is enough.

To add or remove a tool, append a system message with a `tool_addition` or `tool_removal` block and [the beta header for your case](https://platform.claude.com/docs/en/build-with-claude/preserved-thinking/change-tools-or-instructions#tool-changes-details). Do the same when an MCP server or plugin connects.

To turn tools off for one request, set `tool_choice: {"type": "none"}`, and keep `tools` as it was.

## Trim or summarize older turns

To keep recent turns with their thinking, let the API write the summary with [on-demand compaction](https://platform.claude.com/docs/en/build-with-claude/compaction-on-demand#request-a-summary), under the [conditions for kept thinking](https://platform.claude.com/docs/en/build-with-claude/compaction-thinking-blocks#conditions-for-kept-thinking-to-stay-valid). Start `messages` with the compaction block it returns, and remove the messages it summarizes.

If your own code writes the summary, or cuts older turns without one, [remove the kept turns’ thinking or send `"drop_block"`](https://platform.claude.com/docs/en/build-with-claude/preserved-thinking/change-tools-or-instructions#server-side-trimming-details). Each new cut makes the kept turns’ thinking invalid again, so cut rarely, in large steps. To clear old tool results instead, [use context editing](https://platform.claude.com/docs/en/build-with-claude/preserved-thinking/change-tools-or-instructions#clear-old-content).

## Save, resume, or fork a conversation

Store what you sent and what you received, and send exactly that. A resumed conversation is an ordinary next request: `system`, `tools`, and earlier `messages` must have the values they had. For a fork, put the branch’s instruction in its first new user message, or in a system message after that. Thinking can’t move to a conversation with a different history: start that conversation from a summary instead.

A release that changes your system prompt or tools is a change in conversations already running. The fix that makes your code append-only can be one too. Keep sending each running conversation the `system` and `tools` of its last successful request, because its newest thinking was produced after that version. Going back to an earlier version would make that thinking invalid.

Use the updated `system` and `tools` in new conversations. If the release removes a tool or changes an instruction for safety, apply it to running conversations too. Append [a `tool_removal` block](https://platform.claude.com/docs/en/build-with-claude/preserved-thinking/change-tools-or-instructions#tool-changes) or [a system message](https://platform.claude.com/docs/en/build-with-claude/preserved-thinking/change-tools-or-instructions#new-instructions).

## Remove secrets, personal data, or injected text

Safety and privacy come before keeping thinking valid. If a message holds a secret or personal data you must delete, remove that text. Remove it from every message and summary that repeats it, too.

For a tool result with injected instructions, replace its content with a short note such as “Removed.” Keep the `tool_result` block itself, because its `tool_use` needs one. If a [compaction block](https://platform.claude.com/docs/en/build-with-claude/compaction) holds the text, delete the block, and start from your own summary.

Then delete every `thinking` and `redacted_thinking` block after the first place the text appeared. If it was in `system` or `tools`, that’s all of them. Each block can repeat the text, and you can’t read or edit what’s inside. Sending `"drop_block"` isn’t enough here, because it leaves those blocks in your stored history. The conversation carries on without that reasoning.

After an injected result, later turns might already have acted on it. Check the tool calls made since, and undo what you need to.

## Technical details

### Ways code changes assistant turns

* A serializer drops block types it doesn’t know, or reorders, merges, or splits blocks. That changes what came before every later block.
* Code skips thinking blocks that look empty. If it skips all of them, Claude loses that reasoning. If it skips only some, the gap makes the thinking after it invalid.
* A stream parser of your own drops a thinking block that got no text. The SDK’s stream helpers keep it.

### Leave out thinking

Claude loses the reasoning you leave out. Leave out the oldest blocks, the newest, or all of them, but none in between. Each block records the one it was produced after, so a gap makes the blocks after it invalid. Thinking blocks with no other block between them in a turn are checked together, so leave out all of them or none. Once a block is out, keep it out.

While a tool call is open, [send that turn’s thinking back](https://platform.claude.com/docs/en/build-with-claude/thinking/reference/blocks#send-thinking-blocks-back), so that Claude finishes the round with its reasoning.

### Your instructions in a tool loop

The messages go in this order:

```json
[
  {
    "role": "assistant",
    "content": [
      { "type": "thinking", "thinking": "", "signature": "..." },
      {
        "type": "tool_use",
        "id": "toolu_01",
        "name": "run_tests",
        "input": { "path": "tests/" }
      }
    ]
  },
  {
    "role": "user",
    "content": [
      { "type": "tool_result", "tool_use_id": "toolu_01", "content": "2 failed, 48 passed" }
    ]
  },
  {
    "role": "system",
    "content": "Plan mode is off. You can edit files."
  }
]
```

### Write the tool call yourself

Declare a tool that reads files on the first request, or [add it later in a system message](https://platform.claude.com/docs/en/build-with-claude/preserved-thinking/change-tools-or-instructions#tool-changes), and have your code answer Claude’s calls to it. After the next user message, append an `assistant` message with a `tool_use` block for that tool. Directly after it, append a `user` message whose `tool_result` block has the matching `tool_use_id` and holds the file’s text. Claude answers after that:

```json
[
  { "role": "user", "content": "Run the tests again." },
  {
    "role": "assistant",
    "content": [
      {
        "type": "tool_use",
        "id": "toolu_app_agents_md_1",
        "name": "read_file",
        "input": { "path": "AGENTS.md" }
      }
    ]
  },
  {
    "role": "user",
    "content": [
      {
        "type": "tool_result",
        "tool_use_id": "toolu_app_agents_md_1",
        "content": "The file's text"
      }
    ]
  }
]
```

Leave both in place, and append a new pair, with a new `id`, for each new version.

### Your user’s words, and updated values, in a tool loop

If you pass on what your user typed while Claude was working, add it before you send the user message that carries the `tool_result` blocks. Make it a text block after the last `tool_result`.

A value that comes from you can go in a system message instead. After tool results, Claude Sonnet 5.5 and Claude Haiku 5.5 can ignore a user’s words in a system message as a prompt injection. Claude Sonnet 5.5 can do the same with your own instructions and reminders if they come after every tool result.

The user message with the tool results must hold only `tool_result` blocks when the turn also called a [server tool](https://platform.claude.com/docs/en/agents-and-tools/tool-use/handle-tool-calls) that has no result yet, or used programmatic tool calling. Then add the text to the next user message.

### Models that don’t accept system messages

[Availability of mid-conversation system messages](https://platform.claude.com/docs/en/build-with-claude/mid-conversation-system-messages#feature-availability) lists the platforms and models that accept them. On those platforms, the list includes every model with preserved thinking. If you switch to a model that isn’t on the list, see [When a model doesn’t accept system messages](https://platform.claude.com/docs/en/build-with-claude/preserved-thinking#unchosen-switches-details).

### Send a reminder for one turn

Send a reminder as a [turn-scoped system message](https://platform.claude.com/docs/en/build-with-claude/mid-conversation-system-messages#turn-scoped-system-messages): set `clear_at: "next_user_message"`, and send the beta header `mid-conversation-system-clear-at-2026-08-21`. It goes after the user message that carries the `tool_result` blocks:

```json
{
  "role": "system",
  "clear_at": "next_user_message",
  "content": "Run the linter before you report that a task is done."
}
```

At the next user message, even one with only `tool_result` blocks, the API clears it, so Claude stops reading it. On Claude Sonnet 5.5, [don’t send one after every tool result](https://platform.claude.com/docs/en/build-with-claude/preserved-thinking/change-tools-or-instructions#user-words). Keep every reminder in your `messages`, cleared or not, unless it [holds something you must remove](https://platform.claude.com/docs/en/build-with-claude/preserved-thinking/change-tools-or-instructions#remove-sensitive-content). Removing or rewording one makes the thinking after it invalid.

Without the header, send a plain system message and leave it in place. It never clears, so reminders pile up. On a model that takes no system messages, use a text block in the user message.

### Which block and beta header a tool change needs

For the platforms that take each header, see [Mid-conversation tool changes](https://platform.claude.com/docs/en/build-with-claude/mid-conversation-system-messages#mid-conversation-tool-changes).

* **If you know every tool at the start:** Declare them all on the first request, with `defer_loading: true` on those you offer later. Then name the tool in a `tool_addition` or `tool_removal` block of a system message. Beta header: `inline-tools-2026-09-15` or `mid-conversation-tool-changes-2026-07-01`.
* **If you learn of a tool later, or have one whose schema changes:** Define the tool in a `tool_addition` block of a system message. Beta header: `inline-tools-2026-09-15`.
* **If you learn of a tool later, on a platform without the `inline-tools-2026-09-15` header:** Add the tool to the end of `tools` with `defer_loading: true`, which isn’t a change, then offer it by name. Beta header: `mid-conversation-tool-changes-2026-07-01`.
* **If you connect an MCP server through the MCP connector late:** Define its `mcp_toolset` in a `tool_addition` block. Beta headers: `inline-tools-2026-09-15`, plus `mcp-client-2026-09-15` or `mcp-client-2026-11-21`. For platform support and a full request, see [Add an MCP server mid-conversation](https://platform.claude.com/docs/en/build-with-claude/mid-conversation-system-messages#add-an-mcp-server-mid-conversation-beta).

If an MCP server’s tool list can change, see [Pin an MCP server’s tool list](https://platform.claude.com/docs/en/agents-and-tools/mcp-connector#pin-mcp-tool-list).

This system message offers a declared tool by name and defines another, which needs `inline-tools-2026-09-15`:

```json
{
  "role": "system",
  "content": [
    {
      "type": "tool_addition",
      "tool": { "type": "tool_reference", "name": "search_tickets" }
    },
    {
      "type": "tool_addition",
      "tool": {
        "type": "tool_definition",
        "definition": {
          "name": "get_weather",
          "description": "Get the current weather in a city.",
          "input_schema": {
            "type": "object",
            "properties": { "city": { "type": "string" } },
            "required": ["city"]
          }
        }
      }
    }
  ]
}
```

### Tools with `defer_loading`, and the 400 error that names it

A tool with `defer_loading: true` stays out of Claude’s context and the prefix check until a message or tool search result refers to it. Until then, adding, updating, or removing it isn’t a change. Afterward it is. Turning `defer_loading` on or off counts as changing `tools`, too.

Declare at least one tool that isn’t deferred, or the request can get a 400 error that names `defer_loading`.

### Shorten or clear old results and images

Shorten or downscale a tool result or image before you first send it. If your code clears, shortens, or re-encodes something it already sent, the thinking after it becomes invalid. To clear old tool results later, including any images inside them, use context editing. Send `context_management` with an edit of type `clear_tool_uses_20250919`, and the beta header `context-management-2025-06-27`. For the full request and its options, see [Context editing](https://platform.claude.com/docs/en/build-with-claude/context-editing#tool-result-clearing).

### Files you send by URL

For a file by URL, the API compares the bytes it fetched. So when a signed URL expires, a fresh one for the same file is fine. If the content behind a URL can change, send a `file_id` or base64 from the first request.

### If your own code summarizes or cuts older turns

After your own summary or cut, a kept turn’s thinking fails the [prefix check](https://platform.claude.com/docs/en/build-with-claude/preserved-thinking/prefix-checks#prefix-check), because the messages it followed are gone. Remove that thinking, or [send `"drop_block"`](https://platform.claude.com/docs/en/build-with-claude/preserved-thinking/prefix-checks#preserved-thinking-controls). Claude still reads the turn without it.

### Libraries, proxies, and gateways

If other people’s requests pass through your code, your rewrites change their history, and they might not be able to see or fix those changes. Don’t hide the 400 error. If you recover for the caller, say so, because their history still holds the change.

* Pass the `anthropic-beta` header and `thinking.block_binding` through as sent. If your gateway allows only known fields, add `thinking.block_binding` and the `thinking-binding-controls-2026-08-01` beta in that header, or your users can’t choose `"drop_block"`.
* Don’t remove the beta header and forward the setting. That request gets a 400 error.
* Return thinking blocks whose text is empty, and the `input_transformations` array, to the caller.
* Leave a `role: "system"` message where it is. Moving it into `system` makes the thinking already in the conversation invalid.
* Test with [`prefix_mismatch_behavior`](https://platform.claude.com/docs/en/build-with-claude/preserved-thinking/prefix-checks#preserved-thinking-controls) set to `"error"`, which gives the error on every model with preserved thinking.

## Next steps

<CardGroup cols={2}>
  <Card title="Preserved thinking" icon="book" href="https://platform.claude.com/docs/en/build-with-claude/preserved-thinking">
    What preserved thinking is, what a thinking block is tied to, and switching models or accounts.
  </Card>

  <Card title="Fix a thinking block bound to a different conversation" icon="wrench" href="https://platform.claude.com/docs/en/build-with-claude/preserved-thinking/fix-bound-to-a-different-conversation">
    Recover a failing conversation, and see what dropping thinking costs.
  </Card>

  <Card title="Mid-conversation system messages and tool changes" icon="message" href="https://platform.claude.com/docs/en/build-with-claude/mid-conversation-system-messages">
    Where system messages and tool changes go, and which models and platforms take them.
  </Card>
</CardGroup>