---
title: Fix a thinking block bound to a different conversation
url: https://platform.claude.com/docs/en/build-with-claude/preserved-thinking/fix-bound-to-a-different-conversation
description: Get a conversation going again after the 400 error that says a thinking block is bound to a different conversation, find what your code changed, and test that the change is gone.
featureMetadata:
  status: stable
  supportedModels:
    - claude-fable-5-2
    - claude-mythos-5-2
    - claude-fable-5-1
    - claude-mythos-5-1
    - claude-opus-5-6
    - claude-opus-5-5
    - claude-sonnet-5-6
    - claude-sonnet-5-5
    - claude-haiku-5-5
  supportedPlatforms:
    Claude API: stable
    Amazon Bedrock: stable
    Amazon Bedrock (bedrock-runtime): stable
    Claude Platform on AWS: stable
    Claude Models on Google Cloud (Anthropic managed): stable
    Claude Models on Google Cloud (Google managed): stable
    Microsoft Foundry: stable
---

Sending the same request again can’t work, because your history still holds what your code changed. Send `"drop_block"` to [stop the errors now](https://platform.claude.com/docs/en/build-with-claude/preserved-thinking/fix-bound-to-a-different-conversation#prefix-mismatch-error). The long-term fix is to make your code [append-only](https://platform.claude.com/docs/en/build-with-claude/preserved-thinking/prefix-checks#prefix-check).

## Error: The block is bound to a different conversation

The thinking block failed the [prefix check](https://platform.claude.com/docs/en/build-with-claude/preserved-thinking/prefix-checks#prefix-check): something before it changed after Claude produced it (see [What counts as a change](https://platform.claude.com/docs/en/build-with-claude/preserved-thinking/prefix-checks#what-counts-as-an-edit)), or a thinking block between others was left out or moved. The error looks like this, and can go on to [name what changed](https://platform.claude.com/docs/en/build-with-claude/preserved-thinking/fix-bound-to-a-different-conversation#prefix-mismatch-error-details):

```text wrap
messages.1.content.0: Invalid `signature` in `thinking` block. The block is bound to a different conversation. Remove the block, or set `thinking.block_binding.prefix_mismatch_behavior` to "drop_block".
```

“A different conversation” means different content before the block: the [prefix check](https://platform.claude.com/docs/en/build-with-claude/preserved-thinking/prefix-checks#prefix-check) doesn’t compare sessions or users. The error message says to remove the block, but [removing only that block isn’t enough](https://platform.claude.com/docs/en/build-with-claude/preserved-thinking/fix-bound-to-a-different-conversation#remove-by-hand). [Other errors](https://platform.claude.com/docs/en/build-with-claude/preserved-thinking/fix-bound-to-a-different-conversation#similar-errors) can look similar.

If the app isn’t yours, start a new conversation and tell its maintainer. If you [removed a secret, personal data, or injected text](https://platform.claude.com/docs/en/build-with-claude/preserved-thinking/change-tools-or-instructions#remove-sensitive-content), or your requests [turn thinking off](https://platform.claude.com/docs/en/build-with-claude/thinking/turn-off), [remove the thinking by hand](https://platform.claude.com/docs/en/build-with-claude/preserved-thinking/fix-bound-to-a-different-conversation#remove-by-hand) instead of step 1.

<Steps>
  <Step title="Stop the errors now">
    Set `thinking.block_binding.prefix_mismatch_behavior` to `"drop_block"`, and send the [beta header](https://platform.claude.com/docs/en/api/beta-headers#beta-features-on-other-platforms) `anthropic-beta: thinking-binding-controls-2026-08-01`. Do this on every later request in the conversation, because the API doesn’t store the setting between requests. A saved conversation still holds the change, even after you fix your code, so store the setting with it. Set `type` to `"adaptive"`, as shown:

    ```json
    {
      "thinking": {
        "type": "adaptive",
        "block_binding": {
          "prefix_mismatch_behavior": "drop_block"
        }
      }
    }
    ```

    In the SDK, call the beta Messages method and pass the beta, as [the test program](https://platform.claude.com/docs/en/build-with-claude/preserved-thinking/fix-bound-to-a-different-conversation#how-to-tell-whether-your-integration-is-impacted-details) does. If the error [still asks for the header](https://platform.claude.com/docs/en/build-with-claude/preserved-thinking/fix-bound-to-a-different-conversation#setting-not-received), the header didn’t arrive.

    That stops the errors by dropping the invalid thinking, but it [can cost more](https://platform.claude.com/docs/en/build-with-claude/preserved-thinking/fix-bound-to-a-different-conversation#drop-block-cost) and can affect output quality and latency. The next request succeeds, and its `input_transformations` array lists each block the API dropped.

    If your requests don’t set the `thinking` parameter, adding it changes nothing else, because [models with preserved thinking](https://platform.claude.com/docs/en/build-with-claude/preserved-thinking/prefix-checks#outcomes) think adaptively by default.
  </Step>

  <Step title="Long-term fix">
    Make your integration append-only:

    1. Find the change. The error can name it. To find where your code makes it, run `claude update`, then run `/claude-api preserved-thinking-migration` in Claude Code in your code’s repository. Or [look by hand](https://platform.claude.com/docs/en/build-with-claude/preserved-thinking/fix-bound-to-a-different-conversation#find-the-change-details).
    2. Stop making the change, or new conversations can get the error too. [Send an update at the end instead](https://platform.claude.com/docs/en/build-with-claude/preserved-thinking/change-tools-or-instructions).
    3. Keep sending each running conversation the `system` and `tools` of [its last successful request](https://platform.claude.com/docs/en/build-with-claude/preserved-thinking/change-tools-or-instructions#saved-sessions).
  </Step>
</Steps>

If the change was recent, you can undo it instead: put back what your code changed. The thinking from before the change is valid again. Thinking produced since then fails, so remove it or keep sending `"drop_block"`.

## What dropping thinking costs

Claude can spend more output tokens working out reasoning it can no longer read. Dropping the blocks also invalidates the prompt cache from the first dropped block onward.

When something changes on every turn, every turn loses the thinking from earlier turns, so the increase repeats. Run evals on your own workload before you rely on `"drop_block"`.

<Frame>
  ![Four requests after a change: the first is rejected; the next three drop the old thinking and keep each new block](https://platform.claude.com/docs/images/preserved-thinking-drop-block-loss.svg)

  * Four requests
    * Request 1
      * Thinking in request 1, changed
        * thinking 1
        * thinking 2
      * 400 error
    * with drop\_block
    * Request 2
      * Thinking in request 2
        * thinking 1, dropped
        * thinking 2, dropped
        * thinking 3, new
    * Request 3
      * Thinking in request 3
        * thinking 1, dropped
        * thinking 2, dropped
        * thinking 3, kept
        * thinking 4, new
    * Request 4
      * Thinking in request 4
        * thinking 1, dropped
        * thinking 2, dropped
        * thinking 3, kept
        * thinking 4, kept
        * thinking 5, new
  * Key
    * thinking, dropped
    * thinking, kept
    * new
    * a change by your code
</Frame>

Use `"drop_block"` to keep existing conversations going while they hold a change you’re fixing, and for a planned drop, such as [after your own summary](https://platform.claude.com/docs/en/build-with-claude/compaction-thinking-blocks#own-summary). Don’t leave it on to hide a change your code keeps making. You can [stop sending it](https://platform.claude.com/docs/en/build-with-claude/preserved-thinking/fix-bound-to-a-different-conversation#drop-block-cost-details) once the invalid blocks are out of the history.

## Find what your code changed

The change is before the first block that the API names. The 400 error can say what changed, such as `system`, `tools`, a missing thinking block, or the first message that differs. With no error, or one that doesn’t say, [start from what you have](https://platform.claude.com/docs/en/build-with-claude/preserved-thinking/fix-bound-to-a-different-conversation#find-the-change-details), such as a `prefix_binding_mismatch` entry or more output tokens.

## Test your code for prefix check failures

You can trust a test once you’ve seen it fail. First, through your own code, run a session that makes Claude think, and change something on purpose. Send `"drop_block"` for this step, so the response lists every invalid block instead of stopping at the first, as [five steps and a program](https://platform.claude.com/docs/en/build-with-claude/preserved-thinking/fix-bound-to-a-different-conversation#how-to-tell-whether-your-integration-is-impacted-details) show.

Then take that change out, and run your real sessions. On every request, send the beta header `thinking-binding-controls-2026-08-01`, and set [`prefix_mismatch_behavior`](https://platform.claude.com/docs/en/build-with-claude/preserved-thinking/prefix-checks#preserved-thinking-controls) to `"error"`, so a change your code makes in those sessions fails the build with the 400 error.

Test sessions that compact, add tools late, change instructions, [switch models](https://platform.claude.com/docs/en/build-with-claude/preserved-thinking#switching-models), or resume: plain turns don’t reach that code.

A clean run has no `prefix_binding_mismatch` entry and no error. It shows only that the blocks it checked are valid, in the sessions you ran. It proves nothing if:

* the session had no thinking blocks
* your code removes all thinking, or the model doesn’t have preserved thinking
* you didn’t send the beta header, and [the model might let failing blocks through](https://platform.claude.com/docs/en/build-with-claude/preserved-thinking/prefix-checks#outcomes) without an error

## Watch production, and find reasoning lost with no error

Log each 400 error, and [handle it in code](https://platform.claude.com/docs/en/build-with-claude/preserved-thinking/fix-bound-to-a-different-conversation#handle-the-error-in-code) so the conversation carries on. If you leave `prefix_mismatch_behavior` unset instead, [watch production traffic](https://platform.claude.com/docs/en/build-with-claude/preserved-thinking/prefix-checks#watch-production-traffic) for failing thinking that reached Claude.

Reasoning can be lost with no error through `"drop_block"`, a batch item, a model switch, a move to [another account](https://platform.claude.com/docs/en/build-with-claude/preserved-thinking#account-bound-thinking), or code that sends no thinking back. With the beta header, each leaves an entry except the last. For that one, check that your requests hold `thinking` blocks.

## Technical details

### What else the error message can say

The error message goes on to name what changed, where the API can tell, such as `system`, `tools`, the first message or block that differs, content that is missing or new, or an earlier thinking block that is missing or out of order. That sentence’s wording can change, so don’t match on it. If the request had no beta header, the error message adds this sentence:

```text wrap
That setting requires the `thinking-binding-controls-2026-08-01` value in the `anthropic-beta` header.
```

### The error still asks for the header, or says `Extra inputs are not permitted`

If the error still asks for the header, the header didn’t reach the API: a proxy or library might have removed it. A different error, ending `block_binding: Extra inputs are not permitted`, means the same, or that thinking is off.

### Remove the invalid thinking by hand

Use this where you can’t send the setting, or in one of these cases:

* After you removed a secret, personal data, or injected text, because `"drop_block"` leaves the thinking in your stored history.
* When thinking is off (`"disabled"` or `"between_tools"`), because `"drop_block"` needs `"adaptive"`, which would turn thinking on and add output tokens.

1. Remove the block the error names, and every `thinking` and [`redacted_thinking`](https://platform.claude.com/docs/en/build-with-claude/thinking/reference/blocks#redacted-thinking-blocks) block after it, or the same error then names the next invalid one. But if your history holds `role: "system"` messages, or two messages of the same role in a row, remove every `thinking` and `redacted_thinking` block. The error counts such a message as part of the message before it, so the position it names can be lower than the index in your array. The `path` of an `input_transformations` entry counts every message separately.
2. Keep every other block, and send the request again. Don’t put the removed blocks back.

### Errors that look like this one

These errors don’t say that the block is bound to a different conversation, and setting `prefix_mismatch_behavior` might not clear them:

* A message that stops after “Invalid `signature` in `thinking` block” or says “cannot be modified”: [Thinking troubleshooting](https://platform.claude.com/docs/en/build-with-claude/thinking-troubleshooting)
* A message about `budget_tokens`: [Extended thinking troubleshooting](https://platform.claude.com/docs/en/build-with-claude/extended-thinking/troubleshooting)
* A message about `temperature` or a prefilled reply: [Other request fields](https://platform.claude.com/docs/en/build-with-claude/thinking/reference/configuration#other-request-fields)

### When you can stop sending `"drop_block"`

To stop sending `"drop_block"`, remove the blocks it drops and keep the thinking produced since. If nothing else has changed, the conversation then passes with `"error"`.

### Handle the error in code

To handle the error in code, send the beta header and `"error"` on every request, so a failure is a 400 error on every model. When it comes, switch that conversation alone to `"drop_block"` for every later request, store that choice with it, send again once, and log the error. If the same error comes back, the setting didn’t reach the API: see [The error still asks for the header, or says `Extra inputs are not permitted`](https://platform.claude.com/docs/en/build-with-claude/preserved-thinking/fix-bound-to-a-different-conversation#setting-not-received).

Your code has to recognize this error by its `message` field, the exception to the general advice not to match an error’s text. Every 400 error has the type `invalid_request_error`, and this one has no `error.details.error_code`. Match only on “The block is bound to a different conversation”, because the rest of the message can change.

### You have no error, or one that doesn’t say what changed

* **The 400 error, and it names no change:** Compare the requests yourself. One cause is a compaction block sent without removing the messages it summarizes.

* **A `prefix_binding_mismatch` entry:** Compare `system`, `tools`, and `messages` up to the first entry’s `path` with the conversation as it was when that block was produced. If every block is listed, start with `system` and `tools`.

  If nothing differs, look for [an image or document URL whose content changed](https://platform.claude.com/docs/en/build-with-claude/preserved-thinking/change-tools-or-instructions#files-by-id), an MCP server’s changed tool list (see [Pin an MCP server’s tool list](https://platform.claude.com/docs/en/agents-and-tools/mcp-connector#pin-mcp-tool-list)), or a thinking block left out, moved, or put back. Without request logs, send the request again with `"error"`, and read the sentence that says what differs, if there is one.

* **A proxy or library that isn’t yours, in between:** Compare what it sends with what you sent, and point its maintainer to [Libraries, proxies, and gateways](https://platform.claude.com/docs/en/build-with-claude/preserved-thinking/change-tools-or-instructions#libraries-proxies-gateways).

* **Only a suspicion, and no Claude Code:** Capture a conversation’s request bodies, one with a compaction or a tool change. Compare each with the one before, leaving out its new turns.

### Five steps for a test that can fail, and a program that runs them

1. In your own code, send the beta header and `"drop_block"` on each request of a session, to a [model with preserved thinking](https://platform.claude.com/docs/en/build-with-claude/preserved-thinking/prefix-checks#outcomes).
2. Use prompts that make Claude think, and check that the first response has a `thinking` block. With adaptive thinking, Claude can skip thinking on an easy prompt.
3. Fail only on an `input_transformations` entry whose reason is `prefix_binding_mismatch`. A test that wants an empty array also fails after a model switch, because entries with `model_binding_mismatch` or `organization_binding_mismatch` are expected then.
4. Change something on purpose, such as adding a `system` prompt on the third request only.
5. Check that `input_transformations` lists the thinking blocks that sit after the change. If it lists none, check that the history holds a thinking block.

This program does steps 1, 2, 4, and 5. It prints how many thinking blocks and `input_transformations` entries each response has, then each entry, which is what step 3 checks:

<CodeGroup exclude="shell:cURL, shell:CLI">
  <CodeGroupItem language="cURL">
    This workflow needs more logic than a single shell command. Use the [Anthropic SDK](https://platform.claude.com/docs/en/cli-sdks-libraries/overview) to run it.
  </CodeGroupItem>

  <CodeGroupItem language="CLI">
    This workflow needs more logic than a single shell command. Use the [Anthropic SDK](https://platform.claude.com/docs/en/cli-sdks-libraries/overview) to run it.
  </CodeGroupItem>

  ```python Python
  client = anthropic.Anthropic()

  user_turns = [
      "How many positive integers below 500 have exactly 6 positive divisors?",
      "How many have exactly 8?",
      "How many have exactly 10?",
  ]

  messages = []
  for turn, user_turn in enumerate(user_turns, start=1):
      messages.append({"role": "user", "content": user_turn})
      response = client.beta.messages.create(
          model="claude-opus-5-6",
          max_tokens=16000,
          thinking={
              "type": "adaptive",
              "block_binding": {"prefix_mismatch_behavior": "drop_block"},
          },
          # Only the last request adds a system prompt, which changes the prefix on purpose
          system="Answer briefly." if turn == len(user_turns) else anthropic.omit,
          messages=messages,
          betas=["thinking-binding-controls-2026-08-01"],
      )
      messages.append({"role": "assistant", "content": response.content})
      thinking_blocks = sum(block.type == "thinking" for block in response.content)
      entries = response.input_transformations or []
      print(f"thinking blocks: {thinking_blocks}, entries: {len(entries)}")
      for entry in entries:
          if entry.type == "thinking_dropped":
              print(entry.type, entry.path, entry.reason)
  ```

  ```typescript TypeScript
  const client = new Anthropic();

  const userTurns = [
    "How many positive integers below 500 have exactly 6 positive divisors?",
    "How many have exactly 8?",
    "How many have exactly 10?"
  ];

  const messages: Anthropic.Beta.BetaMessageParam[] = [];
  for (const [turnIndex, userTurn] of userTurns.entries()) {
    messages.push({ role: "user", content: userTurn });
    const response = await client.beta.messages.create({
      model: "claude-opus-5-6",
      max_tokens: 16000,
      thinking: {
        type: "adaptive",
        block_binding: { prefix_mismatch_behavior: "drop_block" }
      },
      // Only the last request adds a system prompt, which changes the prefix on purpose
      system: turnIndex === userTurns.length - 1 ? "Answer briefly." : undefined,
      messages,
      betas: ["thinking-binding-controls-2026-08-01"]
    });
    messages.push({ role: "assistant", content: response.content });
    const thinkingBlocks = response.content.filter((block) => block.type === "thinking");
    const entries = response.input_transformations ?? [];
    console.log(`thinking blocks: ${thinkingBlocks.length}, entries: ${entries.length}`);
    for (const entry of entries) {
      if (entry.type === "thinking_dropped") {
        console.log(entry.type, entry.path, entry.reason);
      }
    }
  }
  ```

  ```csharp C#
  using Anthropic.Models.Beta;
  using Anthropic.Models.Beta.Messages;
  using Model = Anthropic.Models.Messages.Model;

  AnthropicClient client = new();

  string[] userTurns =
  [
      "How many positive integers below 500 have exactly 6 positive divisors?",
      "How many have exactly 8?",
      "How many have exactly 10?",
  ];

  List<BetaMessageParam> messages = [];
  foreach (var (turnIndex, userTurn) in userTurns.Index())
  {
      messages.Add(new BetaUserMessageParam { Content = userTurn });
      var response = await client.Beta.Messages.Create(
          new()
          {
              Model = Model.ClaudeOpus5_6,
              MaxTokens = 16000,
              Thinking = new BetaThinkingConfigAdaptive
              {
                  BlockBinding = new()
                  {
                      PrefixMismatchBehavior = BetaThinkingPrefixMismatchBehavior.DropBlock,
                  },
              },
              // Only the last request adds a system prompt, which changes the prefix on purpose
              System = turnIndex == userTurns.Length - 1 ? new("Answer briefly.") : null,
              Messages = messages,
              Betas = [AnthropicBeta.ThinkingBindingControls2026_08_01],
          }
      );
      messages.Add(new BetaAssistantMessageParam
      {
          Content = response.Content.Select(block => new BetaContentBlockParam(block.Json)).ToList(),
      });
      var thinkingBlocks = response.Content.Count(block => block.TryPickThinking(out _));
      var entries = response.InputTransformations ?? [];
      Console.WriteLine($"thinking blocks: {thinkingBlocks}, entries: {entries.Count}");
      foreach (var entry in entries)
      {
          if (entry.TryPickThinkingDropped(out var dropped))
          {
              Console.WriteLine($"{dropped.Type} {dropped.Path} {dropped.Reason.Raw()}");
          }
      }
  }
  ```

  ```go Go
  client := anthropic.NewClient()

  userTurns := []string{
  	"How many positive integers below 500 have exactly 6 positive divisors?",
  	"How many have exactly 8?",
  	"How many have exactly 10?",
  }

  messages := []anthropic.BetaMessageParam{}
  for turnIndex, userTurn := range userTurns {
  	messages = append(messages, anthropic.NewBetaUserMessage(anthropic.NewBetaTextBlock(userTurn)))
  	// Only the last request adds a system prompt, which changes the prefix on purpose
  	var system []anthropic.BetaTextBlockParam
  	if turnIndex == len(userTurns)-1 {
  		system = []anthropic.BetaTextBlockParam{{Text: "Answer briefly."}}
  	}
  	response, err := client.Beta.Messages.New(context.TODO(), anthropic.BetaMessageNewParams{
  		Model:     anthropic.ModelClaudeOpus5_6,
  		MaxTokens: 16000,
  		Thinking: anthropic.BetaThinkingConfigParamUnion{
  			OfAdaptive: &anthropic.BetaThinkingConfigAdaptiveParam{
  				BlockBinding: anthropic.BetaThinkingBlockBindingParam{
  					PrefixMismatchBehavior: anthropic.BetaThinkingPrefixMismatchBehaviorDropBlock,
  				},
  			},
  		},
  		System:   system,
  		Messages: messages,
  		Betas:    []anthropic.AnthropicBeta{anthropic.AnthropicBetaThinkingBindingControls2026_08_01},
  	})
  	if err != nil {
  		log.Fatal(err)
  	}
  	messages = append(messages, response.ToParam())
  	thinkingBlocks := 0
  	for _, block := range response.Content {
  		if block.Type == "thinking" {
  			thinkingBlocks++
  		}
  	}
  	fmt.Printf("thinking blocks: %d, entries: %d\n", thinkingBlocks, len(response.InputTransformations))
  	for _, entry := range response.InputTransformations {
  		if entry.Type == "thinking_dropped" {
  			fmt.Println(entry.Type, entry.Path, entry.Reason)
  		}
  	}
  }
  ```

  ```java Java
  import com.anthropic.models.beta.AnthropicBeta;
  import com.anthropic.models.beta.messages.BetaContentBlock;
  import com.anthropic.models.beta.messages.BetaInputTransformation;
  import com.anthropic.models.beta.messages.BetaMessage;
  import com.anthropic.models.beta.messages.BetaThinkingBlockBinding;
  import com.anthropic.models.beta.messages.BetaThinkingConfigAdaptive;
  import com.anthropic.models.beta.messages.BetaThinkingPrefixMismatchBehavior;
  import com.anthropic.models.beta.messages.MessageCreateParams;
  import com.anthropic.models.messages.Model;

  void main() {
      AnthropicClient client = AnthropicOkHttpClient.fromEnv();

      List<String> userTurns = List.of(
          "How many positive integers below 500 have exactly 6 positive divisors?",
          "How many have exactly 8?",
          "How many have exactly 10?");

      MessageCreateParams.Builder conversation = MessageCreateParams.builder()
          .model(Model.CLAUDE_OPUS_5_6)
          .maxTokens(16000L)
          .thinking(BetaThinkingConfigAdaptive.builder()
              .blockBinding(BetaThinkingBlockBinding.builder()
                  .prefixMismatchBehavior(BetaThinkingPrefixMismatchBehavior.DROP_BLOCK)
                  .build())
              .build())
          .addBeta(AnthropicBeta.THINKING_BINDING_CONTROLS_2026_08_01);

      for (int turnIndex = 0; turnIndex < userTurns.size(); turnIndex++) {
          if (turnIndex == userTurns.size() - 1) {
              // Only the last request adds a system prompt, which changes the prefix on purpose
              conversation.system("Answer briefly.");
          }
          conversation.addUserMessage(userTurns.get(turnIndex));
          BetaMessage response = client.beta().messages().create(conversation.build());
          conversation.addMessage(response);
          long thinkingBlocks = response.content().stream()
              .filter(BetaContentBlock::isThinking)
              .count();
          List<BetaInputTransformation> entries = response.inputTransformations().orElse(List.of());
          IO.println("thinking blocks: " + thinkingBlocks + ", entries: " + entries.size());
          for (BetaInputTransformation entry : entries) {
              entry.thinkingDropped().ifPresent(dropped ->
                  IO.println(entry.type() + " " + dropped.path() + " " + dropped.reason()));
          }
      }
  }
  ```

  ```php PHP
  use Anthropic\Beta\AnthropicBeta;
  use Anthropic\Beta\Messages\BetaThinkingBlock;
  use Anthropic\Beta\Messages\BetaThinkingBlockBinding;
  use Anthropic\Beta\Messages\BetaThinkingConfigAdaptive;
  use Anthropic\Beta\Messages\BetaThinkingDroppedInputTransformation;
  use Anthropic\Beta\Messages\BetaThinkingPrefixMismatchBehavior;
  use Anthropic\Client;
  use Anthropic\Messages\Model;

  $client = new Client();

  $userTurns = [
      'How many positive integers below 500 have exactly 6 positive divisors?',
      'How many have exactly 8?',
      'How many have exactly 10?',
  ];

  $messages = [];
  foreach ($userTurns as $turnIndex => $userTurn) {
      $messages[] = ['role' => 'user', 'content' => $userTurn];
      $response = $client->beta->messages->create(
          model: Model::CLAUDE_OPUS_5_6,
          maxTokens: 16000,
          thinking: BetaThinkingConfigAdaptive::with(
              blockBinding: BetaThinkingBlockBinding::with(
                  prefixMismatchBehavior: BetaThinkingPrefixMismatchBehavior::DROP_BLOCK,
              ),
          ),
          // Only the last request adds a system prompt, which changes the prefix on purpose
          system: $turnIndex === array_key_last($userTurns) ? 'Answer briefly.' : null,
          messages: $messages,
          betas: [AnthropicBeta::THINKING_BINDING_CONTROLS_2026_08_01],
      );
      $messages[] = ['role' => 'assistant', 'content' => $response->content];
      $thinkingBlocks = array_filter(
          $response->content,
          fn ($block) => $block instanceof BetaThinkingBlock,
      );
      $entries = $response->inputTransformations ?? [];
      echo 'thinking blocks: ', count($thinkingBlocks), ', entries: ', count($entries), PHP_EOL;
      foreach ($entries as $entry) {
          if ($entry instanceof BetaThinkingDroppedInputTransformation) {
              echo $entry->type, ' ', $entry->path, ' ', $entry->reason, PHP_EOL;
          }
      }
  }
  ```

  ```ruby Ruby
  client = Anthropic::Client.new

  user_turns = [
    "How many positive integers below 500 have exactly 6 positive divisors?",
    "How many have exactly 8?",
    "How many have exactly 10?"
  ]

  messages = []
  user_turns.each_with_index do |user_turn, turn_index|
    messages << { role: "user", content: user_turn }
    # Only the last request adds a system prompt, which changes the prefix on purpose
    system_param = (turn_index == user_turns.length - 1) ? { system_: "Answer briefly." } : {}
    response = client.beta.messages.create(
      model: Anthropic::Model::CLAUDE_OPUS_5_6,
      max_tokens: 16_000,
      thinking: {
        type: "adaptive",
        block_binding: { prefix_mismatch_behavior: "drop_block" }
      },
      messages: messages,
      betas: [Anthropic::AnthropicBeta::THINKING_BINDING_CONTROLS_2026_08_01],
      **system_param
    )
    messages << { role: "assistant", content: response.content }
    thinking_blocks = response.content.count { |block| block.is_a?(Anthropic::Beta::BetaThinkingBlock) }
    entries = response.input_transformations || []
    puts "thinking blocks: #{thinking_blocks}, entries: #{entries.length}"
    entries.each do |entry|
      if entry.is_a?(Anthropic::Beta::BetaThinkingDroppedInputTransformation)
        puts "#{entry.type} #{entry.path} #{entry.reason}"
      end
    end
  end
  ```

  ```rust Rust
  use anthropic::{
      Client,
      types::{
          beta::{
              AnthropicBeta,
              messages::{
                  BetaContentBlock, BetaInputTransformation, BetaMessageParam,
                  BetaThinkingBlockBinding, BetaThinkingConfigAdaptive,
                  BetaThinkingPrefixMismatchBehavior, MessageCreateParams,
              },
          },
          messages::Model,
      },
  };

  #[tokio::main]
  async fn main() -> anthropic::Result<()> {
      let client = Client::from_env()?;

      let user_turns = [
          "How many positive integers below 500 have exactly 6 positive divisors?",
          "How many have exactly 8?",
          "How many have exactly 10?",
      ];

      let binding = BetaThinkingBlockBinding::new()
          .prefix_mismatch_behavior(BetaThinkingPrefixMismatchBehavior::DropBlock);
      let mut params = MessageCreateParams::builder()
          .model(Model::ClaudeOpus5_6)
          .max_tokens(16_000)
          .messages([])
          .thinking(BetaThinkingConfigAdaptive::new().block_binding(binding))
          .add_beta(AnthropicBeta::ThinkingBindingControls2026_08_01)
          .build();

      for (turn, user_turn) in (1..).zip(user_turns) {
          params = params.add_message(BetaMessageParam::user(user_turn));
          // Only the last request adds a system prompt, which changes the prefix on purpose
          if turn == user_turns.len() {
              params = params.system("Answer briefly.");
          }
          let response = client.beta().messages().create(&params).await?;

          let thinking_blocks = response
              .content
              .iter()
              .filter(|block| matches!(block, BetaContentBlock::Thinking(_)))
              .count();
          let entries = response
              .input_transformations
              .as_deref()
              .unwrap_or_default();
          println!(
              "thinking blocks: {thinking_blocks}, entries: {}",
              entries.len()
          );
          for entry in entries {
              if let BetaInputTransformation::ThinkingDropped(dropped) = entry {
                  println!("{} {} {}", entry.kind(), dropped.path, dropped.reason);
              }
          }
          params = params.add_message(response);
      }
      Ok(())
  }
  ```
</CodeGroup>

```text Output wrap
thinking blocks: 1, entries: 0
thinking blocks: 1, entries: 0
thinking blocks: 1, entries: 2
thinking_dropped messages.1.content.0 prefix_binding_mismatch
thinking_dropped messages.3.content.0 prefix_binding_mismatch
```

Claude can skip thinking on a turn, so your counts might be lower. With `"error"` in place of `"drop_block"`, the third request gets [the 400 error](https://platform.claude.com/docs/en/build-with-claude/preserved-thinking/fix-bound-to-a-different-conversation#prefix-mismatch-error).

### What each `input_transformations` entry means, and which are yours to fix

With the beta header, a response from a model that supports thinking has the `input_transformations` array beside `usage`. It’s empty when nothing was dropped and nothing invalid was let through. When you stream, it’s in the `message_start` event’s `message`; after a mid-stream fallback, the final `message_delta` event carries the one that counts. Unlike the error’s position, `path` is always the block’s place as you sent it:

```json
{
  "input_transformations": [
    {
      "type": "thinking_dropped",
      "path": "messages.1.content.0",
      "reason": "prefix_binding_mismatch"
    }
  ]
}
```

Each entry’s `type` and `reason`, and what they mean:

* **`thinking_dropped`, `prefix_binding_mismatch`:** What came before this block isn’t what it recorded. Yours to fix: [Find what your code changed](https://platform.claude.com/docs/en/build-with-claude/preserved-thinking/fix-bound-to-a-different-conversation#find-the-change).
* **`thinking_mismatch_allowed`, `prefix_binding_mismatch`:** The same, but Claude read the block unchanged, and it’s billed. This entry appears only where the setting is unset, on [some models](https://platform.claude.com/docs/en/build-with-claude/preserved-thinking/prefix-checks#outcomes). Yours to fix.
* **`thinking_dropped`, `model_binding_mismatch`:** This model can’t read blocks from the model that produced it. Not yours to fix: [keep sending the whole conversation](https://platform.claude.com/docs/en/build-with-claude/preserved-thinking#switching-models).
* **`thinking_dropped`, `organization_binding_mismatch`:** Another account produced the block, so [the API dropped it](https://platform.claude.com/docs/en/build-with-claude/preserved-thinking#account-bound-thinking). Not yours to fix.

Ignore an entry whose `type` or `reason` you don’t recognize.

### Batches and token counting

* **[Message Batches](https://platform.claude.com/docs/en/build-with-claude/batch-processing):** An item that leaves `prefix_mismatch_behavior` unset never gets the 400 error. The API drops the invalid blocks, or, on [some models](https://platform.claude.com/docs/en/build-with-claude/preserved-thinking/prefix-checks#outcomes), can let them through. An item that sets `"error"` resolves as `errored` when a block fails the prefix check. `block_binding` goes in the item’s `params.thinking`.
* **[Token counting](https://platform.claude.com/docs/en/build-with-claude/token-counting):** On the Claude API, token counting can return the same 400 error, and accepts `prefix_mismatch_behavior` under the same header. It leaves dropped blocks out of the count, and returns no `input_transformations`.

## Next steps

<CardGroup cols={2}>
  <Card title="Change tools or instructions without failing the prefix check" icon="edit" href="https://platform.claude.com/docs/en/build-with-claude/preserved-thinking/change-tools-or-instructions">
    What to send instead of each change your code makes to a conversation.
  </Card>

  <Card title="Preserved thinking" icon="book" href="https://platform.claude.com/docs/en/build-with-claude/preserved-thinking">
    What preserved thinking is, what a thinking block is tied to, and switching models or accounts.
  </Card>

  <Card title="Thinking troubleshooting" icon="wrench" href="https://platform.claude.com/docs/en/build-with-claude/thinking-troubleshooting">
    Fixes for other thinking errors, such as a signature that doesn’t verify.
  </Card>
</CardGroup>