---
title: Prefix checks on thinking blocks
url: https://platform.claude.com/docs/en/build-with-claude/preserved-thinking/prefix-checks
description: What the prefix check compares, which models run it, what happens when a request fails it, and how to handle the 400 error and the case with no error.
featureMetadata:
  status: stable
  supportedModels:
    - claude-fable-5-2
    - claude-mythos-5-2
    - claude-fable-5-1
    - claude-mythos-5-1
    - claude-opus-5-6
    - claude-opus-5-5
    - claude-sonnet-5-6
    - claude-sonnet-5-5
    - claude-haiku-5-5
  supportedPlatforms:
    Claude API: stable
    Amazon Bedrock: stable
    Amazon Bedrock (bedrock-runtime): stable
    Claude Platform on AWS: stable
    Claude Models on Google Cloud (Anthropic managed): stable
    Claude Models on Google Cloud (Google managed): stable
    Microsoft Foundry: stable
---

Each request that sends thinking blocks back to a [model with preserved thinking](https://platform.claude.com/docs/en/build-with-claude/preserved-thinking/prefix-checks#outcomes) gets a prefix check. A prefix check fails if `system`, `tools`, or an earlier message changed after Claude produced a block. It also fails if a thinking block between others was left out or moved.

Failing the prefix check might or might not result in a 400 error, [depending on the model](https://platform.claude.com/docs/en/build-with-claude/preserved-thinking/prefix-checks#outcomes). The defensive approach is to [handle both cases](https://platform.claude.com/docs/en/build-with-claude/preserved-thinking/prefix-checks#handle-either-outcome).

## Who the prefix check affects

You have nothing to change if one of these is true:

* Claude Code, claude.ai, or Claude Managed Agents manages your conversation history.
* The Claude Agent SDK manages the history, and the system prompt you give the SDK stays the same.
* Your code follows [the three habits of an append-only integration](https://platform.claude.com/docs/en/build-with-claude/preserved-thinking/prefix-checks#prefix-check), and nothing rewrites its requests on the way. With the MCP connector, your code must also [pin each server’s tool list](https://platform.claude.com/docs/en/agents-and-tools/mcp-connector#pin-mcp-tool-list).
* You call no [model with preserved thinking](https://platform.claude.com/docs/en/build-with-claude/preserved-thinking/prefix-checks#outcomes).

If your requests pass through a library, proxy, or gateway, [compare what it sends with what you sent](https://platform.claude.com/docs/en/build-with-claude/preserved-thinking/fix-bound-to-a-different-conversation#find-the-change-details). If you run one, see [Libraries, proxies, and gateways](https://platform.claude.com/docs/en/build-with-claude/preserved-thinking/change-tools-or-instructions#libraries-proxies-gateways) for what to pass through.

## What must stay the same, and why

Make your integration append-only. Three habits do it:

1. Send each assistant turn back exactly as the API returned it, including thinking blocks whose text is empty.
2. Build `system` and `tools` once for each conversation, and send that copy every time.
3. Put every update in a new message at the end, and leave it there.

Each thinking block’s reasoning is about exactly what came before it: `system`, `tools`, and every earlier message. That content is the block’s *prefix*, and it’s what the [prefix check](https://platform.claude.com/docs/en/build-with-claude/preserved-thinking/prefix-checks#prefix-check-details) compares.

The prefix check is similar to prompt caching, except that a change makes the thinking after it invalid instead of only missing the cache.

Take an app that puts today’s date in its system prompt. At midnight the date changes, and so does the prefix of the thinking already in the conversation. That thinking becomes invalid, and the next request can fail. An append-only app keeps the system prompt as it was, and states the new date in [a message at the end](https://platform.claude.com/docs/en/build-with-claude/preserved-thinking/change-tools-or-instructions#changing-context).

<Frame>
  ![An update at the end keeps all thinking valid; a change to turn 2, or to system, invalidates the thinking after it](https://platform.claude.com/docs/images/preserved-thinking-add-or-change.svg)

  * Three versions of the conversation
    * Add an update at the end
      * Add an update at the end
        * system
          * tools
        * message 1
          * thinking 1, valid
        * message 2
          * thinking 2, valid
        * message 3
          * thinking 3, valid
        * message 4, added
          * thinking 4, valid
    * Change turn 2’s message
      * Change turn 2’s message
        * system
          * tools
        * message 1
          * thinking 1, valid
        * message 2, changed
          * thinking 2, invalid
        * message 3
          * thinking 3, invalid
        * message 4
          * thinking 4, valid
    * Change system or tools
      * Change system or tools
        * system
          * tools
        * message 1
          * thinking 1, invalid
        * message 2
          * thinking 2, invalid
        * message 3
          * thinking 3, invalid
        * message 4
          * thinking 4, valid
  * Key
    * your message
    * thinking, valid
    * changed or added
    * thinking, invalid
</Frame>

A change makes only the thinking that already follows it invalid. The thinking before it and the thinking Claude produces afterward stay valid.

## If your code changes the system prompt, tools, or history

| If your code… | What to do |
| ----- | ----- |
| Rebuilds the system prompt with the date, a mode, or instruction files | Stop changing `system`. [Append your own instructions as a system message](https://platform.claude.com/docs/en/build-with-claude/preserved-thinking/change-tools-or-instructions#new-instructions), a `role: "system"` entry in `messages`, and [state new values in the newest turn](https://platform.claude.com/docs/en/build-with-claude/preserved-thinking/change-tools-or-instructions#changing-context). For text that other people can edit, see [Text that other people can edit](https://platform.claude.com/docs/en/build-with-claude/preserved-thinking/change-tools-or-instructions#untrusted-text) instead. |
| Adds, removes, or rewords a tool, or gains tools when an MCP server connects | Stop changing `tools`, and [add or remove tools in a system message](https://platform.claude.com/docs/en/build-with-claude/preserved-thinking/change-tools-or-instructions#tool-changes). |
| Trims, collapses, or summarizes older turns, and keeps the latest ones unchanged | [Let the API write the summary, or remove the kept turns’ thinking](https://platform.claude.com/docs/en/build-with-claude/preserved-thinking/change-tools-or-instructions#server-side-trimming). |

Other causes, such as skipping thinking blocks whose text is empty or rebuilding a saved conversation, have fixes of their own: see [Change tools or instructions without failing the prefix check](https://platform.claude.com/docs/en/build-with-claude/preserved-thinking/change-tools-or-instructions). To find yours, [have an agent check your code](https://platform.claude.com/docs/en/build-with-claude/preserved-thinking#hand-to-an-agent).

## What each model does when the prefix check fails

The following models have preserved thinking. They run the prefix check on the Claude API and [some cloud platforms](https://platform.claude.com/docs/en/build-with-claude/preserved-thinking#feature-availability). Unless you [choose a behavior](https://platform.claude.com/docs/en/build-with-claude/preserved-thinking/prefix-checks#preserved-thinking-controls) with `prefix_mismatch_behavior` (java, php: `prefixMismatchBehavior`; csharp, go: `PrefixMismatchBehavior`), the result of a failed check depends on the model you send the request to:

| Model with preserved thinking | Result |
| ----- | ----- |
| Claude Fable 5.2 | 400 error |
| Claude Mythos 5.2 | 400 error |
| Claude Mythos 5.1 | 400 error |
| Claude Opus 5.6 | 400 error |
| Claude Sonnet 5.6 | 400 error |
| Claude Fable 5.1 | [Possible 400 error](https://platform.claude.com/docs/en/build-with-claude/preserved-thinking/prefix-checks#possible-400-error) |
| Claude Opus 5.5 | [Possible 400 error](https://platform.claude.com/docs/en/build-with-claude/preserved-thinking/prefix-checks#possible-400-error) |
| Claude Sonnet 5.5 | [Possible 400 error](https://platform.claude.com/docs/en/build-with-claude/preserved-thinking/prefix-checks#possible-400-error) |
| Claude Haiku 5.5 | [Possible 400 error](https://platform.claude.com/docs/en/build-with-claude/preserved-thinking/prefix-checks#possible-400-error) |

The Message Batches API is an exception. [Batch items](https://platform.claude.com/docs/en/build-with-claude/preserved-thinking/fix-bound-to-a-different-conversation#batches) that leave `prefix_mismatch_behavior` (java, php: `prefixMismatchBehavior`; csharp, go: `PrefixMismatchBehavior`) unset get no error, and the API can drop the failing blocks.

<Tip>
  Code that follows [the three habits of an append-only integration](https://platform.claude.com/docs/en/build-with-claude/preserved-thinking/prefix-checks#prefix-check) doesn’t cause prefix check failures.
</Tip>

### Models with a possible 400 error

On a model marked “Possible 400 error,” there are two cases for a request that fails the prefix check:

* **A 400 error:** The API rejects the request.
* **No error:** The failing blocks reach the model like any other input, and you’re billed for them. Claude works from reasoning about content that has since changed.

You can [check which case a request gets](https://platform.claude.com/docs/en/build-with-claude/preserved-thinking/prefix-checks#check-which-case), but write your code to [handle both cases](https://platform.claude.com/docs/en/build-with-claude/preserved-thinking/prefix-checks#handle-either-outcome).

On two platforms, the 400 error on these models depends on when your account or project first used any Claude model there:

* **Amazon Bedrock:** The error applies to AWS accounts that first used Claude on Bedrock on or after August 31, 2026.
* **Claude Models on Google Cloud (Google managed):** The error applies to Google Cloud projects that first used Claude there on or after August 31, 2026.

Accounts and projects that first used Claude on those platforms before that date can get either case.

## Handle both cases

For one result on every request, make your integration append-only or set `prefix_mismatch_behavior`. Otherwise, your code must handle both behaviors.

* **Append-only:** with [the three habits](https://platform.claude.com/docs/en/build-with-claude/preserved-thinking/prefix-checks#prefix-check), your code doesn’t make a request fail the prefix check.
* **The setting:** with `"error"` on every request, each failure is a 400 error, and you [catch it in code](https://platform.claude.com/docs/en/build-with-claude/preserved-thinking/fix-bound-to-a-different-conversation#handle-the-error-in-code).
* **Both behaviors:** if you leave the setting unset, catch the 400 error, and [watch for failing thinking that reached Claude](https://platform.claude.com/docs/en/build-with-claude/preserved-thinking/prefix-checks#watch-production-traffic).

After a 400 error, send `"drop_block"` on that conversation’s later requests to recover. It has a cost: see [What dropping thinking costs](https://platform.claude.com/docs/en/build-with-claude/preserved-thinking/fix-bound-to-a-different-conversation#drop-block-cost). Don’t send it on all your conversations to hide errors.

## Technical details

### How the prefix check works

The models with preserved thinking record a fingerprint of each thinking block’s prefix in its `signature`. The API reference calls the prefix check the conversation check, and the 400 error says that a failing block `is bound to a different conversation`.

### Which models run the prefix check

The prefix check runs on the Claude API and on [some cloud platforms](https://platform.claude.com/docs/en/build-with-claude/preserved-thinking#feature-availability). It checks thinking blocks that a [model with preserved thinking](https://platform.claude.com/docs/en/build-with-claude/preserved-thinking/prefix-checks#outcomes) produced, on requests to one of those models. On the Claude API, other models, such as Claude Opus 5, don’t run it, and it doesn’t cover their blocks.

### What counts as a change

* **Each block is checked against its own record.** The API compares what’s before a block in this request with what its signature recorded when Claude produced it. Your last request plays no part. The prefix check looks only at content, not at sessions, IDs, or users. The same content in a new request or a fork passes it.
* **The prefix check compares what you sent, not what Claude read.** [Compaction at a token threshold](https://platform.claude.com/docs/en/build-with-claude/compaction-threshold) and context editing change only what Claude reads, so they never count. After a threshold compaction block, the API compares only the messages from that block on, plus `system` and `tools`. With [async tools](https://platform.claude.com/docs/en/agents-and-tools/tool-use/async-tools-with-other-features#preserved-thinking), it also compares each tool call that was still running at that block and the call’s last result before it. On-demand compaction has its own conditions: see [Conditions for kept thinking to stay valid](https://platform.claude.com/docs/en/build-with-claude/compaction-thinking-blocks#conditions-for-kept-thinking-to-stay-valid). For a file sent by URL and, on the Claude API, [an MCP tool list](https://platform.claude.com/docs/en/agents-and-tools/mcp-connector#pin-mcp-tool-list), the API compares what it fetched instead.
* **The thinking you send must be an unbroken run.** Thinking blocks aren’t compared as content. But each one you send, apart from the first, must have the same previous thinking block as when Claude produced it. So you can [leave out the oldest, the newest, or all of them](https://platform.claude.com/docs/en/build-with-claude/preserved-thinking/change-tools-or-instructions#leave-out-thinking), but not one in between.

A change can be as small as one word of a tool description. Changing, inserting, moving, or deleting an earlier message counts, whatever its role. So does changing text before a thinking block in its own message.

### What doesn’t count

| This doesn’t count | Because |
| ----- | ----- |
| `model`, `effort`, `max_tokens`, `tool_choice`, `metadata`, `thinking.display`, and other parameters | Only `system`, `tools`, and messages are compared |
| JSON formatting or key order | The API compares parsed JSON, not its text |
| `cache_control` markers | They say where to cache, and aren’t content that Claude reads |
| A tool with `defer_loading: true` that nothing has referred to | It isn’t in Claude’s context until something refers to it |

### Set `prefix_mismatch_behavior`

The [beta header](https://platform.claude.com/docs/en/api/beta-headers#beta-features-on-other-platforms) `thinking-binding-controls-2026-08-01` adds the setting `thinking.block_binding.prefix_mismatch_behavior` and the response’s `input_transformations` array.

| Value | If a block fails the prefix check |
| ----- | ----- |
| `"error"` | The API rejects the request with a 400 error that names the first invalid block |
| `"drop_block"` | The API drops the invalid blocks, and the request succeeds. You aren’t billed for those blocks, but [dropping them can cost more](https://platform.claude.com/docs/en/build-with-claude/preserved-thinking/fix-bound-to-a-different-conversation#drop-block-cost) |
| Not set or `null` | [Depends on the model](https://platform.claude.com/docs/en/build-with-claude/preserved-thinking/prefix-checks#outcomes) |

Blocks that fail the prefix check stay invalid on every later request that sends them, while the change is in place. The setting acts on the one request that carries it. With thinking off (`"disabled"` or `"between_tools"`), sending it is a 400 error on every model.

The following request sets `prefix_mismatch_behavior` to `"drop_block"`. On a first turn there’s no thinking to send back, so `input_transformations` comes back empty:

<CodeGroup>
  ```bash cURL
  curl https://api.anthropic.com/v1/messages \
    -H "x-api-key: $ANTHROPIC_API_KEY" \
    -H "anthropic-version: 2026-10-21" \
    -H "anthropic-beta: thinking-binding-controls-2026-08-01" \
    -H "content-type: application/json" \
    -d '{
      "model": "claude-opus-5-6",
      "max_tokens": 16000,
      "thinking": {
        "type": "adaptive",
        "block_binding": {
          "prefix_mismatch_behavior": "drop_block"
        }
      },
      "messages": [
        {
          "role": "user",
          "content": "What is the greatest common divisor of 1071 and 462?"
        }
      ]
    }'
  ```

  ```bash CLI
  ant beta:messages create --beta thinking-binding-controls-2026-08-01 <<'YAML'
  model: claude-opus-5-6
  max_tokens: 16000
  thinking:
    type: adaptive
    block_binding:
      prefix_mismatch_behavior: drop_block
  messages:
    - role: user
      content: What is the greatest common divisor of 1071 and 462?
  YAML
  ```

  ```python Python
  client = anthropic.Anthropic()

  response = client.beta.messages.create(
      model="claude-opus-5-6",
      max_tokens=16000,
      thinking={
          "type": "adaptive",
          "block_binding": {"prefix_mismatch_behavior": "drop_block"},
      },
      messages=[
          {
              "role": "user",
              "content": "What is the greatest common divisor of 1071 and 462?",
          }
      ],
      betas=["thinking-binding-controls-2026-08-01"],
  )

  for block in response.content:
      if block.type == "text":
          print(block.text)

  print(f"Input transformations: {len(response.input_transformations or [])}")
  ```

  ```typescript TypeScript
  const client = new Anthropic();

  const response = await client.beta.messages.create({
    model: "claude-opus-5-6",
    max_tokens: 16000,
    thinking: {
      type: "adaptive",
      block_binding: { prefix_mismatch_behavior: "drop_block" }
    },
    messages: [
      { role: "user", content: "What is the greatest common divisor of 1071 and 462?" }
    ],
    betas: ["thinking-binding-controls-2026-08-01"]
  });

  for (const block of response.content) {
    if (block.type === "text") {
      console.log(block.text);
    }
  }
  console.log(`Input transformations: ${response.input_transformations?.length ?? 0}`);
  ```

  ```csharp C#
  using Anthropic.Models.Beta;
  using Anthropic.Models.Beta.Messages;
  using Model = Anthropic.Models.Messages.Model;

  AnthropicClient client = new();

  var response = await client.Beta.Messages.Create(
      new()
      {
          Model = Model.ClaudeOpus5_6,
          MaxTokens = 16000,
          Thinking = new BetaThinkingConfigAdaptive
          {
              BlockBinding = new()
              {
                  PrefixMismatchBehavior = BetaThinkingPrefixMismatchBehavior.DropBlock,
              },
          },
          Messages =
          [
              new BetaUserMessageParam
              {
                  Content = "What is the greatest common divisor of 1071 and 462?",
              },
          ],
          Betas = [AnthropicBeta.ThinkingBindingControls2026_08_01],
      }
  );

  foreach (var block in response.Content)
  {
      if (block.TryPickText(out var textBlock))
      {
          Console.WriteLine(textBlock.Text);
      }
  }

  Console.WriteLine($"Input transformations: {response.InputTransformations?.Count ?? 0}");
  ```

  ```go Go
  client := anthropic.NewClient()

  response, err := client.Beta.Messages.New(context.TODO(), anthropic.BetaMessageNewParams{
  	Model:     anthropic.ModelClaudeOpus5_6,
  	MaxTokens: 16000,
  	Thinking: anthropic.BetaThinkingConfigParamUnion{
  		OfAdaptive: &anthropic.BetaThinkingConfigAdaptiveParam{
  			BlockBinding: anthropic.BetaThinkingBlockBindingParam{
  				PrefixMismatchBehavior: anthropic.BetaThinkingPrefixMismatchBehaviorDropBlock,
  			},
  		},
  	},
  	Messages: []anthropic.BetaMessageParam{
  		anthropic.NewBetaUserMessage(anthropic.NewBetaTextBlock("What is the greatest common divisor of 1071 and 462?")),
  	},
  	Betas: []anthropic.AnthropicBeta{anthropic.AnthropicBetaThinkingBindingControls2026_08_01},
  })
  if err != nil {
  	log.Fatal(err)
  }

  for _, block := range response.Content {
  	if textBlock, ok := block.AsAny().(anthropic.BetaTextBlock); ok {
  		fmt.Println(textBlock.Text)
  	}
  }
  fmt.Printf("Input transformations: %d\n", len(response.InputTransformations))
  ```

  ```java Java
  import com.anthropic.models.beta.AnthropicBeta;
  import com.anthropic.models.beta.messages.BetaMessage;
  import com.anthropic.models.beta.messages.BetaThinkingBlockBinding;
  import com.anthropic.models.beta.messages.BetaThinkingConfigAdaptive;
  import com.anthropic.models.beta.messages.BetaThinkingPrefixMismatchBehavior;
  import com.anthropic.models.beta.messages.MessageCreateParams;
  import com.anthropic.models.messages.Model;

  void main() {
      AnthropicClient client = AnthropicOkHttpClient.fromEnv();

      MessageCreateParams params = MessageCreateParams.builder()
          .model(Model.CLAUDE_OPUS_5_6)
          .maxTokens(16000L)
          .addBeta(AnthropicBeta.THINKING_BINDING_CONTROLS_2026_08_01)
          .thinking(BetaThinkingConfigAdaptive.builder()
              .blockBinding(BetaThinkingBlockBinding.builder()
                  .prefixMismatchBehavior(BetaThinkingPrefixMismatchBehavior.DROP_BLOCK)
                  .build())
              .build())
          .addUserMessage("What is the greatest common divisor of 1071 and 462?")
          .build();

      BetaMessage response = client.beta().messages().create(params);

      response.content().stream()
          .flatMap(block -> block.text().stream())
          .forEach(textBlock -> IO.println(textBlock.text()));
      IO.println("Input transformations: "
          + response.inputTransformations().map(List::size).orElse(0));
  }
  ```

  ```php PHP
  use Anthropic\Beta\AnthropicBeta;
  use Anthropic\Beta\Messages\BetaTextBlock;
  use Anthropic\Beta\Messages\BetaThinkingBlockBinding;
  use Anthropic\Beta\Messages\BetaThinkingConfigAdaptive;
  use Anthropic\Beta\Messages\BetaThinkingPrefixMismatchBehavior;
  use Anthropic\Client;
  use Anthropic\Messages\Model;

  $client = new Client();

  $response = $client->beta->messages->create(
      model: Model::CLAUDE_OPUS_5_6,
      maxTokens: 16000,
      thinking: BetaThinkingConfigAdaptive::with(
          blockBinding: BetaThinkingBlockBinding::with(
              prefixMismatchBehavior: BetaThinkingPrefixMismatchBehavior::DROP_BLOCK,
          ),
      ),
      messages: [
          ['role' => 'user', 'content' => 'What is the greatest common divisor of 1071 and 462?'],
      ],
      betas: [AnthropicBeta::THINKING_BINDING_CONTROLS_2026_08_01],
  );

  foreach ($response->content as $block) {
      if ($block instanceof BetaTextBlock) {
          echo $block->text, PHP_EOL;
      }
  }

  echo 'Input transformations: ', count($response->inputTransformations ?? []), PHP_EOL;
  ```

  ```ruby Ruby
  client = Anthropic::Client.new

  response = client.beta.messages.create(
    model: Anthropic::Model::CLAUDE_OPUS_5_6,
    max_tokens: 16_000,
    thinking: {
      type: "adaptive",
      block_binding: { prefix_mismatch_behavior: "drop_block" }
    },
    messages: [
      { role: "user", content: "What is the greatest common divisor of 1071 and 462?" }
    ],
    betas: [Anthropic::AnthropicBeta::THINKING_BINDING_CONTROLS_2026_08_01]
  )

  response.content.each do |block|
    puts block.text if block.is_a?(Anthropic::Beta::BetaTextBlock)
  end

  puts "Input transformations: #{response.input_transformations&.length || 0}"
  ```

  ```rust Rust
  use anthropic::{
      Client,
      types::{
          beta::{
              AnthropicBeta,
              messages::{
                  BetaMessageParam, BetaThinkingBlockBinding, BetaThinkingConfigAdaptive,
                  BetaThinkingPrefixMismatchBehavior, MessageCreateParams,
              },
          },
          messages::Model,
      },
  };

  #[tokio::main]
  async fn main() -> anthropic::Result<()> {
      let client = Client::from_env()?;

      let binding = BetaThinkingBlockBinding::new()
          .prefix_mismatch_behavior(BetaThinkingPrefixMismatchBehavior::DropBlock);
      let question = BetaMessageParam::user("What is the greatest common divisor of 1071 and 462?");
      let params = MessageCreateParams::builder()
          .model(Model::ClaudeOpus5_6)
          .max_tokens(16_000)
          .messages([question])
          .thinking(BetaThinkingConfigAdaptive::new().block_binding(binding))
          .add_beta(AnthropicBeta::ThinkingBindingControls2026_08_01)
          .build();
      let response = client.beta().messages().create(params).await?;
      println!("{}", response.text());

      let transformations = response.input_transformations.unwrap_or_default();
      println!("Input transformations: {}", transformations.len());
      Ok(())
  }
  ```
</CodeGroup>

### Watch production traffic

With `prefix_mismatch_behavior` unset, a request that fails the prefix check might get no error on [some models](https://platform.claude.com/docs/en/build-with-claude/preserved-thinking/prefix-checks#outcomes). The thinking blocks that failed it then reach the model. To find those blocks in production traffic, send the `thinking-binding-controls-2026-08-01` beta header, leave the setting unset, and log each response’s `input_transformations` array. The header adds that array and doesn’t change what the model receives.

Each of those blocks gets its own `thinking_mismatch_allowed` entry in that array. One entry looks like this:

```json
{
  "input_transformations": [
    {
      "type": "thinking_mismatch_allowed",
      "path": "messages.1.content.0",
      "reason": "prefix_binding_mismatch"
    }
  ]
}
```

To find the change, see [Find what your code changed](https://platform.claude.com/docs/en/build-with-claude/preserved-thinking/fix-bound-to-a-different-conversation#find-the-change).

### Check which case you get

On [some models](https://platform.claude.com/docs/en/build-with-claude/preserved-thinking/prefix-checks#outcomes), a request that fails the prefix check might get the 400 error or no error. This test shows which one a request gets:

1. Take a conversation that holds a thinking block from one of those models. Change or add the system prompt (`system`). The block then fails the prefix check, because the system prompt changed after Claude produced the block.
2. Send it to the same model with the `thinking-binding-controls-2026-08-01` beta header, and leave `prefix_mismatch_behavior` unset.

The response is one of these:

* **A [400 error](https://platform.claude.com/docs/en/build-with-claude/preserved-thinking/fix-bound-to-a-different-conversation#prefix-mismatch-error) that says `bound to a different conversation`:** The request got the 400 error.
* **A 200 response whose `input_transformations` array has `thinking_mismatch_allowed` entries:** The request got no error. Each entry names a thinking block that failed the prefix check and reached Claude.
* **A 200 response whose `input_transformations` array is empty:** No block failed the prefix check, so the test shows nothing. Check that the conversation holds a thinking block from that model.

The result describes that one request and promises nothing about later ones, so write your code to [handle both cases](https://platform.claude.com/docs/en/build-with-claude/preserved-thinking/prefix-checks#handle-either-outcome).

## Next steps

<CardGroup cols={2}>
  <Card title="Change tools or instructions without failing the prefix check" icon="edit" href="https://platform.claude.com/docs/en/build-with-claude/preserved-thinking/change-tools-or-instructions">
    What to send instead of each change your code makes to a conversation.
  </Card>

  <Card title="Fix a thinking block bound to a different conversation" icon="wrench" href="https://platform.claude.com/docs/en/build-with-claude/preserved-thinking/fix-bound-to-a-different-conversation">
    Recover a failing conversation, find what your code changes, and test that it’s gone.
  </Card>

  <Card title="Preserved thinking" icon="book" href="https://platform.claude.com/docs/en/build-with-claude/preserved-thinking">
    What preserved thinking is, what a thinking block is tied to, and switching models or accounts.
  </Card>
</CardGroup>